Commercial Customers
API, Console, Team & Enterprise plans
30 articles
- I have a zero data retention agreement with Anthropic. What products does it apply to?
- Is my data used for model training?
- How do you use personal data in model training?
- How long do you store my organization’s data?
- Where are your servers located? Do you host your models on EU servers?
- What personal data will be processed by Computer use?
- What Personal data is collected when using dictation on the Claude Mobile Apps?
- Configure custom data retention controls for Enterprise plans
- How does Clio analyze usage patterns while protecting user data?
- Does Claude use my team members’ location?
- Data retention practices for Covered Models
- What is Anthropic’s policy for handling governmental requests for user information?
- Why am I receiving an 'Output blocked by content filtering policy' error?
- I think a user is infringing my copyright. How do I report it?
- How do I view and sign your Data Processing Addendum (DPA)?
- Does Anthropic crawl data from the web, and how can site owners block the crawler?
