Consumers
Claude Free, Pro & Max plans
28 articles
- How long do you store my data?
- How Do You Use Personal Data in Model Training?
- Is my data used for model training?
- What personal data is collected when using dictation on the Claude mobile apps?
- How does Anthropic protect the personal data of Claude users?
- How does Clio analyze usage patterns while protecting user data?
- Does Claude use my location?
- Updates to our Acceptable Use Policy (now “Usage Policy”), Consumer Terms of Service, and Privacy Policy
- Consumer Terms of Service Updates
- Terms of Service Updates
- Why am I receiving an 'Output blocked by content filtering policy' error?
- I think a user is infringing my copyright. How do I report it?
- Updates to our Privacy Policy
- Can you delete data sent via Claude?
- What is Anthropic’s policy for handling governmental requests for user information?
- Deleting Claude accounts
- Export your Claude data
- Share and unshare chats
- How can I delete or rename a conversation?
- How do I change my model improvement privacy settings?
- Privacy rights requests relating to Anthropic’s training data
